---
name: metrics-review
description: Review and analyze product metrics with trend analysis and actionable insights. Use when running a weekly, monthly, or quarterly metrics review, investigating a sudden spike or drop, comparing performance against targets, or turning raw numbers into a scorecard with recommended actions.
argument-hint: "<time period or metric focus>"
---

# Metrics Review

> If you see unfamiliar placeholders or need to check which tools are connected, see [CONNECTORS.md](../../CONNECTORS.md).

Review and analyze product metrics, identify trends, and surface actionable insights.

## Usage

```
/metrics-review $ARGUMENTS
```

## Workflow

### 1. Gather Metrics Data

If **~~product analytics** is connected:
- Pull key product metrics for the relevant time period
- Get comparison data (previous period, same period last year, targets)
- Pull segment breakdowns if available

If no analytics tool is connected, ask the user to provide:
- The metrics and their values (paste a table, screenshot, or describe)
- Comparison data (previous period, targets)
- Any context on recent changes (launches, incidents, seasonality)

Ask the user:
- What time period to review? (last week, last month, last quarter)
- What metrics to focus on? Or should we review the full product metrics suite?
- Are there specific targets or goals to compare against?
- Any known events that might explain changes (launches, outages, marketing campaigns, seasonality)?

### 2. Organize the Metrics

Structure the review using a metrics hierarchy: North Star metric at the top, L1 health indicators (acquisition, activation, engagement, retention, revenue, satisfaction), and L2 diagnostic metrics for drill-down. See **Product Metrics Hierarchy** below for full definitions.

If the user has not defined their metrics hierarchy, help them identify their North Star and key L1 metrics before proceeding.

### 3. Analyze Trends

For each key metric:
- **Current value**: What is the metric today?
- **Trend**: Up, down, or flat compared to previous period? Over what timeframe?
- **vs Target**: How does it compare to the goal or target?
- **Rate of change**: Is the trend accelerating or decelerating?
- **Anomalies**: Any sudden changes, spikes, or drops?

Identify correlations:
- Do changes in one metric correlate with changes in another?
- Are there leading indicators that predict lagging metric changes?
- Do segment breakdowns reveal that an aggregate trend is driven by a specific cohort?

### 4. Generate the Review

#### Summary
2-3 sentences: overall product health, most notable changes, key callout.

#### Metric Scorecard
Table format for quick scanning:

| Metric | Current | Previous | Change | Target | Status |
|--------|---------|----------|--------|--------|--------|
| [Metric] | [Value] | [Value] | [+/- %] | [Target] | [On track / At risk / Miss] |

#### Trend Analysis
For each metric worth discussing:
- What happened and how significant is the change
- Why it likely happened (attribution based on known events, correlated metrics, segment analysis)
- Whether this is a one-time event or a sustained trend

#### Bright Spots
What is going well:
- Metrics beating targets
- Positive trends to sustain
- Segments or features showing strong performance

#### Areas of Concern
What needs attention:
- Metrics missing targets or trending negatively
- Early warning signals before they become problems
- Metrics where we lack visibility or understanding

#### Recommended Actions
Specific next steps based on the analysis:
- Investigations to run (dig deeper into a concerning trend)
- Experiments to launch (test hypotheses about what could improve a metric)
- Investments to make (double down on what is working)
- Alerts to set (monitor a metric more closely)

#### Context and Caveats
- Known data quality issues
- Events that affect comparability (outages, holidays, launches)
- Metrics we should be tracking but are not yet

### 5. Follow Up

After generating the review:
- Ask if any metric needs deeper investigation
- Offer to create a dashboard spec for ongoing monitoring
- Offer to draft experiment proposals for areas of concern
- Offer to set up a metrics review template for recurring use

## Product Metrics Hierarchy

### North Star Metric
The single metric that best captures the core value your product delivers to users. It should be:

- **Value-aligned**: Moves when users get more value from the product
- **Leading**: Predicts long-term business success (revenue, retention)
- **Actionable**: The product team can influence it through their work
- **Understandable**: Everyone in the company can understand what it means and why it matters

**Examples by product type**:
- Collaboration tool: Weekly active teams with 3+ members contributing
- Marketplace: Weekly transactions completed
- SaaS platform: Weekly active users completing core workflow
- Content platform: Weekly engaged reading/viewing time
- Developer tool: Weekly deployments using the tool

### L1 Metrics (Health Indicators)
The 5-7 metrics that together paint a complete picture of product health. These map to the key stages of the user lifecycle:

**Acquisition**: Are new users finding the product?
- New signups or trial starts (volume and trend)
- Signup conversion rate (visitors to signups)
- Channel mix (where are new users coming from)
- Cost per acquisition (for paid channels)

**Activation**: Are new users reaching the value moment?
- Activation rate: % of new users who complete the key action that predicts retention
- Time to activate: how long from signup to activation
- Setup completion rate: % who complete onboarding steps
- First value moment: when users first experience the core product value

**Engagement**: Are active users getting value?
- DAU / WAU / MAU: active users at different timeframes
- DAU/MAU ratio (stickiness): what fraction of monthly users come back daily
- Core action frequency: how often users do the thing that matters most
- Session depth: how much users do per session
- Feature adoption: % of users using key features

**Retention**: Are users coming back?
- D1, D7, D30 retention: % of users who return after 1 day, 7 days, 30 days
- Cohort retention curves: how retention evolves for each signup cohort
- Churn rate: % of users or revenue lost per period
- Resurrection rate: % of churned users who come back

**Monetization**: Is value translating to revenue?
- Conversion rate: free to paid (for freemium)
- MRR / ARR: monthly or annual recurring revenue
- ARPU / ARPA: average revenue per user or account
- Expansion revenue: revenue growth from existing customers
- Net revenue retention: revenue retention including expansion and contraction

**Satisfaction**: How do users feel about the product?
- NPS: Net Promoter Score
- CSAT: Customer Satisfaction Score
- Support ticket volume and resolution time
- App store ratings and review sentiment

### L2 Metrics (Diagnostic)
Detailed metrics used to investigate changes in L1 metrics:

- Funnel conversion at each step
- Feature-level usage and adoption
- Segment-specific breakdowns (by plan, company size, geography, user role)
- Performance metrics (page load time, error rate, API latency)
- Content-specific engagement (which features, pages, or content types drive engagement)

## Common Product Metrics

### DAU / WAU / MAU
**What they measure**: Unique users who perform a qualifying action in a day, week, or month.

**Key decisions**:
- What counts as "active"? A login? A page view? A core action? Define this carefully — different definitions tell different stories.
- Which timeframe matters most? DAU for daily-use products (messaging, email). WAU for weekly-use products (project management). MAU for less frequent products (tax software, travel booking).

**How to use them**:
- DAU/MAU ratio (stickiness): values above 0.5 indicate a daily habit. Below 0.2 suggests infrequent usage.
- Trend matters more than absolute number. Is active usage growing, flat, or declining?
- Segment by user type. Power users and casual users behave very differently.

### Retention
**What it measures**: Of users who started in period X, what % are still active in period Y?

**Common retention timeframes**:
- D1 (next day): Was the first experience good enough to come back?
- D7 (one week): Did the user establish a habit?
- D30 (one month): Is the user retained long-term?
- D90 (three months): Is this a durable user?

**How to use retention**:
- Plot retention curves by cohort. Look for: initial drop-off (activation problem), steady decline (engagement problem), or flattening (good — you have a stable retained base).
- Compare cohorts over time. Are newer cohorts retaining better than older ones? That means product improvements are working.
- Segment retention by activation behavior. Users who completed onboarding vs those who did not. Users who used feature X vs those who did not.

### Conversion
**What it measures**: % of users who move from one stage to the next.

**Common conversion funnels**:
- Visitor to signup
- Signup to activation (key value moment)
- Free to paid (trial conversion)
- Trial to paid subscription
- Monthly to annual plan

**How to use conversion**:
- Map the full funnel and measure conversion at each step
- Identify the biggest drop-off points — these are your highest-leverage improvement opportunities
- Segment conversion by source, plan, user type. Different segments convert very differently.
- Track conversion over time. Is it improving as you iterate on the experience?

### Activation
**What it measures**: % of new users who reach the moment where they first experience the product's core value.

**Defining activation**:
- Look at retained users vs churned users. What actions did retained users take that churned users did not?
- The activation event should be strongly predictive of long-term retention
- It should be achievable within the first session or first few days
- Examples: created first project, invited a teammate, completed first workflow, connected an integration

**How to use activation**:
- Track activation rate for every signup cohort
- Measure time to activate — faster is almost always better
- Build onboarding flows that guide users to the activation moment
- A/B test activation flows and measure impact on retention, not just activation rate

## Goal Setting Frameworks

### OKRs (Objectives and Key Results)

**Objectives**: Qualitative, aspirational goals that describe what you want to achieve.
- Inspiring and memorable
- Time-bound (quarterly or annually)
- Directional, not metric-specific

**Key Results**: Quantitative measures that tell you if you achieved the objective.
- Specific and measurable
- Time-bound with a clear target
- Outcome-based, not output-based
- 2-4 Key Results per Objective

**Example**:
```
Objective: Make our product indispensable for daily workflows

Key Results:
- Increase DAU/MAU ratio from 0.35 to 0.50
- Increase D30 retention for new users from 40% to 55%
- 3 core workflows with >80% task completion rate
```

### OKR Best Practices
- Set OKRs that are ambitious but achievable. 70% completion is the target for stretch OKRs.
- Key Results should measure outcomes (user behavior, business results), not outputs (features shipped, tasks completed).
- Do not have too many OKRs. 2-3 objectives with 2-4 KRs each is plenty.
- OKRs should be uncomfortable. If you are confident you will hit all of them, they are not ambitious enough.
- Review OKRs at mid-period. Adjust effort allocation if some KRs are clearly off track.
- Grade OKRs honestly at end of period. 0.0-0.3 = missed, 0.4-0.6 = progress, 0.7-1.0 = achieved.

### Setting Metric Targets
- **Baseline**: What is the current value? You need a reliable baseline before setting a target.
- **Benchmark**: What do comparable products achieve? Industry benchmarks provide context.
- **Trajectory**: What is the current trend? If the metric is already improving at 5% per month, a 6% target is not ambitious.
- **Effort**: How much investment are you putting behind this? Bigger bets warrant more ambitious targets.
- **Confidence**: How confident are you in hitting the target? Set a "commit" (high confidence) and a "stretch" (ambitious).

## Metric Review Cadences

### Weekly Metrics Check
**Purpose**: Catch issues quickly, monitor experiments, stay in touch with product health.
**Duration**: 15-30 minutes.
**Attendees**: Product manager, maybe engineering lead.

**What to review**:
- North Star metric: current value, week-over-week change
- Key L1 metrics: any notable movements
- Active experiments: results and statistical significance
- Anomalies: any unexpected spikes or drops
- Alerts: anything that triggered a monitoring alert

**Action**: If something looks off, investigate. Otherwise, note it and move on.

### Monthly Metrics Review
**Purpose**: Deeper analysis of trends, progress against goals, strategic implications.
**Duration**: 30-60 minutes.
**Attendees**: Product team, key stakeholders.

**What to review**:
- Full L1 metric scorecard with month-over-month trends
- Progress against quarterly OKR targets
- Cohort analysis: are newer cohorts performing better?
- Feature adoption: how are recent launches performing?
- Segment analysis: any divergence between user segments?

**Action**: Identify 1-3 areas to investigate or invest in. Update priorities if metrics reveal new information.

### Quarterly Business Review
**Purpose**: Strategic assessment of product performance, goal-setting for next quarter.
**Duration**: 60-90 minutes.
**Attendees**: Product, engineering, design, leadership.

**What to review**:
- OKR scoring for the quarter
- Trend analysis for all L1 metrics over the quarter
- Year-over-year comparisons
- Competitive context: market changes and competitor movements
- What worked and what did not

**Action**: Set OKRs for next quarter. Adjust product strategy based on what the data shows.

## Dashboard Design Principles

### Effective Product Dashboards
A good dashboard answers the question "How is the product doing?" at a glance.

**Principles**:

1. **Start with the question, not the data**. What decisions does this dashboard support? Design backwards from the decision.

2. **Hierarchy of information**. The most important metric should be the most visually prominent. North Star at the top, L1 metrics next, L2 metrics available on drill-down.

3. **Context over numbers**. A number without context is meaningless. Always show: current value, comparison (previous period, target, benchmark), trend direction.

4. **Fewer metrics, more insight**. A dashboard with 50 metrics helps no one. Focus on 5-10 that matter. Put everything else in a detailed report.

5. **Consistent time periods**. Use the same time period for all metrics on a dashboard. Mixing daily and monthly metrics creates confusion.

6. **Visual status indicators**. Use color to indicate health at a glance:
   - Green: on track or improving
   - Yellow: needs attention or flat
   - Red: off track or declining

7. **Actionability**. Every metric on the dashboard should be something the team can influence. If you cannot act on it, it does not belong on the product dashboard.

### Dashboard Layout

**Top row**: North Star metric with trend line and target.

**Second row**: L1 metrics scorecard — current value, change, target, status for each key metric.

**Third row**: Key funnels or conversion metrics — visual funnel showing drop-off at each stage.

**Fourth row**: Recent experiments and launches — active A/B tests, recent feature launches with early metrics.

**Bottom / drill-down**: L2 metrics, segment breakdowns, and detailed time series for investigation.

### Dashboard Anti-Patterns
- **Vanity metrics**: Metrics that always go up but do not indicate health (total signups ever, total page views)
- **Too many metrics**: Dashboards that require scrolling to see. If it does not fit on one screen, cut metrics.
- **No comparison**: Raw numbers without context (current value with no previous period or target)
- **Stale dashboards**: Metrics that have not been updated or reviewed in months
- **Output dashboards**: Measuring team activity (tickets closed, PRs merged) instead of user and business outcomes
- **One dashboard for all audiences**: Executives, PMs, and engineers need different views. One size does not fit all.

### Alerting
Set alerts for metrics that require immediate attention:

- **Threshold alerts**: Metric drops below or rises above a critical threshold (error rate > 1%, conversion < 5%)
- **Trend alerts**: Metric shows sustained decline over multiple days/weeks
- **Anomaly alerts**: Metric deviates significantly from expected range

**Alert hygiene**:
- Every alert should be actionable. If you cannot do anything about it, do not alert on it.
- Review and tune alerts regularly. Too many false positives and people ignore all alerts.
- Define an owner for each alert. Who responds when it fires?
- Set appropriate severity levels. Not everything is P0.

## Output Format

Use tables for the scorecard. Use clear status indicators. Keep the summary tight — the reader should get the essential story in 30 seconds.

## Tips

- Start with the "so what" — what is the most important thing in this metrics review? Lead with that.
- Absolute numbers without context are useless. Always show comparisons (vs previous period, vs target, vs benchmark).
- Be careful about attribution. Correlation is not causation. If a metric moved, acknowledge uncertainty about why.
- Segment analysis often reveals that an aggregate metric masks important differences. A flat overall number might hide one segment growing and another shrinking.
- Not all metric movements matter. Small fluctuations are noise. Focus attention on meaningful changes.
- If a metric is missing its target, do not just report the miss — recommend what to do about it.
- Metrics reviews should drive decisions. If the review does not lead to at least one action, it was not useful.
