---
name: write-spec
description: Write a feature spec or PRD from a problem statement or feature idea. Use when turning a vague idea or user request into a structured document, scoping a feature with goals and non-goals, defining success metrics and acceptance criteria, or breaking a big ask into a phased spec.
argument-hint: "<feature or problem statement>"
---

# Write Spec

> If you see unfamiliar placeholders or need to check which tools are connected, see [CONNECTORS.md](../../CONNECTORS.md).

Write a feature specification or product requirements document (PRD).

## Usage

```
/write-spec $ARGUMENTS
```

## Workflow

### 1. Understand the Feature

Ask the user what they want to spec. Accept any of:
- A feature name ("SSO support")
- A problem statement ("Enterprise customers keep asking for centralized auth")
- A user request ("Users want to export their data as CSV")
- A vague idea ("We should do something about onboarding drop-off")

### 2. Gather Context

Ask the user for the following. Be conversational — do not dump all questions at once. Ask the most important ones first and fill in gaps as you go:

- **User problem**: What problem does this solve? Who experiences it?
- **Target users**: Which user segment(s) does this serve?
- **Success metrics**: How will we know this worked?
- **Constraints**: Technical constraints, timeline, regulatory requirements, dependencies
- **Prior art**: Has this been attempted before? Are there existing solutions?

### 3. Pull Context from Connected Tools

If **~~project tracker** is connected:
- Search for related tickets, epics, or features
- Pull in any existing requirements or acceptance criteria
- Identify dependencies on other work items

If **~~knowledge base** is connected:
- Search for related research documents, prior specs, or design docs
- Pull in relevant user research findings
- Find related meeting notes or decision records

If **~~design** is connected:
- Pull related mockups, wireframes, or design explorations
- Search for design system components relevant to the feature

If these tools are not connected, work entirely from what the user provides. Do not ask the user to connect tools — just proceed with available information.

### 4. Generate the PRD

Produce a structured PRD with these sections. See **PRD Structure** below for detailed guidance on what each section should contain.

- **Problem Statement**: The user problem, who is affected, and impact of not solving it (2-3 sentences)
- **Goals**: 3-5 specific, measurable outcomes tied to user or business metrics
- **Non-Goals**: 3-5 things explicitly out of scope, with brief rationale for each
- **User Stories**: Standard format ("As a [user type], I want [capability] so that [benefit]"), grouped by persona
- **Requirements**: Categorized as Must-Have (P0), Nice-to-Have (P1), and Future Considerations (P2), each with acceptance criteria
- **Success Metrics**: Leading indicators (change quickly) and lagging indicators (change over time), with specific targets
- **Open Questions**: Unresolved questions tagged with who needs to answer (engineering, design, legal, data)
- **Timeline Considerations**: Hard deadlines, dependencies, and phasing

### 5. Review and Iterate

After generating the PRD:
- Ask the user if any sections need adjustment
- Offer to expand on specific sections
- Offer to create follow-up artifacts (design brief, engineering ticket breakdown, stakeholder pitch)

## PRD Structure

### Problem Statement
- Describe the user problem in 2-3 sentences
- Who experiences this problem and how often
- What is the cost of not solving it (user pain, business impact, competitive risk)
- Ground this in evidence: user research, support data, metrics, or customer feedback

### Goals
- 3-5 specific, measurable outcomes this feature should achieve
- Each goal should answer: "How will we know this succeeded?"
- Distinguish between user goals (what users get) and business goals (what the company gets)
- Goals should be outcomes, not outputs ("reduce time to first value by 50%" not "build onboarding wizard")

### Non-Goals
- 3-5 things this feature explicitly will NOT do
- Adjacent capabilities that are out of scope for this version
- For each non-goal, briefly explain why it is out of scope (not enough impact, too complex, separate initiative, premature)
- Non-goals prevent scope creep during implementation and set expectations with stakeholders

### User Stories
Write user stories in standard format: "As a [user type], I want [capability] so that [benefit]"

Guidelines:
- The user type should be specific enough to be meaningful ("enterprise admin" not just "user")
- The capability should describe what they want to accomplish, not how
- The benefit should explain the "why" — what value does this deliver
- Include edge cases: error states, empty states, boundary conditions
- Include different user types if the feature serves multiple personas
- Order by priority — most important stories first

Example:
- "As a team admin, I want to configure SSO for my organization so that my team members can log in with their corporate credentials"
- "As a team member, I want to be automatically redirected to my company's SSO login so that I do not need to remember a separate password"
- "As a team admin, I want to see which members have logged in via SSO so that I can verify the rollout is working"

### Requirements

**Must-Have (P0)**: The feature cannot ship without these. These represent the minimum viable version of the feature. Ask: "If we cut this, does the feature still solve the core problem?" If no, it is P0.

**Nice-to-Have (P1)**: Significantly improves the experience but the core use case works without them. These often become fast follow-ups after launch.

**Future Considerations (P2)**: Explicitly out of scope for v1 but we want to design in a way that supports them later. Documenting these prevents accidental architectural decisions that make them hard later.

For each requirement:
- Write a clear, unambiguous description of the expected behavior
- Include acceptance criteria (see below)
- Note any technical considerations or constraints
- Flag dependencies on other teams or systems

### Open Questions
- Questions that need answers before or during implementation
- Tag each with who should answer (engineering, design, legal, data, stakeholder)
- Distinguish between blocking questions (must answer before starting) and non-blocking (can resolve during implementation)

### Timeline Considerations
- Hard deadlines (contractual commitments, events, compliance dates)
- Dependencies on other teams' work or releases
- Suggested phasing if the feature is too large for one release

## User Story Writing

Good user stories are:
- **Independent**: Can be developed and delivered on their own
- **Negotiable**: Details can be discussed, the story is not a contract
- **Valuable**: Delivers value to the user (not just the team)
- **Estimable**: The team can roughly estimate the effort
- **Small**: Can be completed in one sprint/iteration
- **Testable**: There is a clear way to verify it works

### Common Mistakes in User Stories
- Too vague: "As a user, I want the product to be faster" — what specifically should be faster?
- Solution-prescriptive: "As a user, I want a dropdown menu" — describe the need, not the UI widget
- No benefit: "As a user, I want to click a button" — why? What does it accomplish?
- Too large: "As a user, I want to manage my team" — break this into specific capabilities
- Internal focus: "As the engineering team, we want to refactor the database" — this is a task, not a user story

## Requirements Categorization

### MoSCoW Framework
- **Must have**: Without these, the feature is not viable. Non-negotiable.
- **Should have**: Important but not critical for launch. High-priority fast follows.
- **Could have**: Desirable if time permits. Will not delay delivery if cut.
- **Won't have (this time)**: Explicitly out of scope. May revisit in future versions.

### Tips for Categorization
- Be ruthless about P0s. The tighter the must-have list, the faster you ship and learn.
- If everything is P0, nothing is P0. Challenge every must-have: "Would we really not ship without this?"
- P1s should be things you are confident you will build soon, not a wish list.
- P2s are architectural insurance — they guide design decisions even though you are not building them now.

## Success Metrics Definition

### Leading Indicators
Metrics that change quickly after launch (days to weeks):
- **Adoption rate**: % of eligible users who try the feature
- **Activation rate**: % of users who complete the core action
- **Task completion rate**: % of users who successfully accomplish their goal
- **Time to complete**: How long the core workflow takes
- **Error rate**: How often users encounter errors or dead ends
- **Feature usage frequency**: How often users return to use the feature

### Lagging Indicators
Metrics that take time to develop (weeks to months):
- **Retention impact**: Does this feature improve user retention?
- **Revenue impact**: Does this drive upgrades, expansion, or new revenue?
- **NPS / satisfaction change**: Does this improve how users feel about the product?
- **Support ticket reduction**: Does this reduce support load?
- **Competitive win rate**: Does this help win more deals?

### Setting Targets
- Targets should be specific: "50% adoption within 30 days" not "high adoption"
- Base targets on comparable features, industry benchmarks, or explicit hypotheses
- Set a "success" threshold and a "stretch" target
- Define the measurement method: what tool, what query, what time window
- Specify when you will evaluate: 1 week, 1 month, 1 quarter post-launch

## Acceptance Criteria

Write acceptance criteria in Given/When/Then format or as a checklist:

**Given/When/Then**:
- Given [precondition or context]
- When [action the user takes]
- Then [expected outcome]

Example:
- Given the admin has configured SSO for their organization
- When a team member visits the login page
- Then they are automatically redirected to the organization's SSO provider

**Checklist format**:
- [ ] Admin can enter SSO provider URL in organization settings
- [ ] Team members see "Log in with SSO" button on login page
- [ ] SSO login creates a new account if one does not exist
- [ ] SSO login links to existing account if email matches
- [ ] Failed SSO attempts show a clear error message

### Tips for Acceptance Criteria
- Cover the happy path, error cases, and edge cases
- Be specific about the expected behavior, not the implementation
- Include what should NOT happen (negative test cases)
- Each criterion should be independently testable
- Avoid ambiguous words: "fast", "user-friendly", "intuitive" — define what these mean concretely

## Scope Management

### Recognizing Scope Creep
Scope creep happens when:
- Requirements keep getting added after the spec is approved
- "Small" additions accumulate into a significantly larger project
- The team is building features no user asked for ("while we're at it...")
- The launch date keeps moving without explicit re-scoping
- Stakeholders add requirements without removing anything

### Preventing Scope Creep
- Write explicit non-goals in every spec
- Require that any scope addition comes with a scope removal or timeline extension
- Separate "v1" from "v2" clearly in the spec
- Review the spec against the original problem statement — does everything serve it?
- Time-box investigations: "If we cannot figure out X in 2 days, we cut it"
- Create a "parking lot" for good ideas that are not in scope

## Output Format

Use markdown with clear headers. Keep the document scannable — busy stakeholders should be able to read just the headers and bold text to get the gist.

## Tips

- Be opinionated about scope. It is better to have a tight, well-defined spec than an expansive vague one.
- If the user's idea is too big for one spec, suggest breaking it into phases and spec the first phase.
- Success metrics should be specific and measurable, not vague ("improve user experience").
- Non-goals are as important as goals. They prevent scope creep during implementation.
- Open questions should be genuinely open — do not include questions you can answer from context.
